---
title: Get a Model
url: https://platform.claude.com/docs/en/api/models/retrieve
---

# Get a Model

**GET** `/v1/models/{model_id}`

Get a specific model.

The Models API response can be used to determine information about a specific model or resolve a model alias to a model ID.

## Path parameters

- `model_id: string`

  Model identifier or alias.

## Headers

- `"anthropic-version": optional string`

  The version of the Claude API you want to use.

  Read more about versioning and our version history [here](https://platform.claude.com/docs/en/api/versioning?sdk=http).

- `"anthropic-workspace-id": optional string`

  Optional header to select the Workspace for this request. The value is a Workspace ID (for example, `wrkspc_011CZkZaBF1tNoB5wlCeusgy`).

  Only needed for credentials that can act on more than one Workspace. A credential that belongs to a specific Workspace may omit it; if sent, it must match that Workspace.

## Returns

- `ModelInfo object`

  - `type: "model"`

    Object type.

    For Models, this is always `"model"`.

    default: model

  - `id: string`

    Unique model identifier.

  - `capabilities: ModelCapabilities or null`

    Object mapping capability names to their support details. Keys are always present for all known capabilities.

    - `async_tools: CapabilitySupport`

      Whether the model accepts async tools: the `wait_20261101` tool, a `tool_result` whose `status` is `running`, and later results for the same tool call. When `supported` is false, a request that uses any of them gets a 400 from this model.

      - `supported: boolean`

        Whether this capability is supported by the model.

    - `batch: CapabilitySupport`

      Whether the model supports the Batch API.

    - `citations: CapabilitySupport`

      Whether the model supports citation generation.

    - `code_execution: CapabilitySupport`

      Whether code that the model runs in the code execution tool can call the request's other tools, as in programmatic tool calling and dynamic filtering for web search and web fetch. Support for the code execution tool itself is in `server_tools.code_execution`.

    - `context_management: ContextManagementCapability`

      Context management support and available strategies.

      - `clear_thinking_20251015: CapabilitySupport or null`

        Whether the clear_thinking_20251015 strategy is supported.

      - `clear_tool_uses_20250919: CapabilitySupport or null`

        Whether the clear_tool_uses_20250919 strategy is supported.

      - `compact_20260112: CapabilitySupport or null`

        Whether the compact_20260112 strategy is supported.

      - `supported: boolean`

        Whether this capability is supported by the model.

    - `effort: EffortCapability`

      Effort (reasoning_effort) support and available levels.

      - `high: CapabilitySupport`

        Whether the model supports high effort level.

      - `low: CapabilitySupport`

        Whether the model supports low effort level.

      - `max: CapabilitySupport`

        Whether the model supports max effort level.

      - `medium: CapabilitySupport`

        Whether the model supports medium effort level.

      - `supported: boolean`

        Whether this capability is supported by the model.

      - `xhigh: CapabilitySupport or null`

        Whether the model supports xhigh effort level.

    - `image_input: CapabilitySupport`

      Whether the model accepts image content blocks.

    - `pdf_input: CapabilitySupport`

      Whether the model accepts PDF content blocks.

    - `server_tools: ServerToolsCapability`

      Whether this model supports the web search and code execution server tools. `supported` is true when the model supports at least one of the tools. A supported tool can still be rejected for your organization, for example when an admin has turned web search off.

      - `code_execution: CapabilitySupport`

        Whether the model supports the code execution tool: true when the model supports at least one version of the tool, not necessarily every version.

      - `supported: boolean`

        Whether this capability is supported by the model.

      - `web_search: CapabilitySupport`

        Whether the model supports the web search tool: true when the model supports at least one version of the tool, not necessarily every version.

    - `structured_outputs: CapabilitySupport`

      Whether the model supports structured output / JSON mode / strict tool schemas.

    - `thinking: ThinkingCapability`

      Thinking capability and supported type configurations.

      - `supported: boolean`

        Whether this capability is supported by the model.

      - `types: ThinkingTypes`

        Supported thinking type configurations.

        - `adaptive: CapabilitySupport`

          Whether the model accepts thinking with type 'adaptive' (the model decides whether and how much to think).

        - `between_tools: CapabilitySupport`

          Whether the model accepts thinking with type 'between_tools' (thinking turned off, and any short progress updates the model writes between tool calls come back as thinking blocks). False exactly when a request that sends it gets a 400 from this model. A request that sends 'between_tools' can still be rejected for another reason, such as an effort level the model does not allow with thinking off.

        - `disabled: CapabilitySupport`

          Whether the model accepts thinking with type 'disabled' (thinking turned off). False exactly when a request that sends it gets a 400 from this model. True on a model that does not support thinking. A request that sends 'disabled' can still be rejected for another reason, such as an effort level the model does not allow with thinking off.

        - `enabled: CapabilitySupport`

          Whether the model accepts thinking with type 'enabled' (extended thinking with a caller-set `budget_tokens`).

  - `created_at: string`

    RFC 3339 datetime string representing the time at which the model was released. May be set to an epoch value if the release date is unknown.

    format: date-time

  - `deprecated_at: string or null`

    RFC 3339 datetime string representing the time of the model's most recent deprecation. Populated for `deprecated` and `retired` models; `null` while the model is `active`.

    format: date-time

  - `display_name: string`

    A human-readable name for the model.

  - `lifecycle: "active" or "deprecated" or "retired"`

    The model's current lifecycle stage.

    - `active`: The model is available for use, open to new adopters, and not scheduled for retirement.
    - `deprecated`: The model remains callable for organizations with existing access, but is headed for retirement and closed to new adopters.
    - `retired`: The model is no longer available for use; inference requests naming it fail. It remains in the catalogue as the historical record of its retirement.

    default: active

    - `"active"`

    - `"deprecated"`

    - `"retired"`

  - `line: ModelLine or null`

    The model line this model belongs to, such as `opus` for both Claude Opus 4.5 and Claude Opus 4.6. More lines may be added. `null` when the model belongs to no line; do not infer a line from the `id`.

    - `"haiku"`

    - `"sonnet"`

    - `"opus"`

    - `"fable"`

    - `"mythos"`

  - `max_input_tokens: number or null`

    Maximum input context window size in tokens for this model.

  - `max_tokens: number or null`

    Maximum value for the `max_tokens` parameter when using this model.

  - `retires_at: string or null`

    RFC 3339 datetime string representing the model's currently scheduled retirement date. The schedule can be revised until retirement occurs; `null` while the model is `active` or while no retirement is scheduled. A past date on a `deprecated` model means retirement is overdue, not that it has occurred: `lifecycle` is the retirement signal.

    format: date-time

## Errors

Any method can also return the general [HTTP errors](https://platform.claude.com/docs/en/api/errors?sdk=http).

Each code below is the value of `error.details.error_code` in the response body.

- `claude_code_key_creator_not_member` (HTTP status 400)

  The API key belongs to the Claude Code workspace, and the user who created it is no longer a member of the organization or of that workspace.

- `organization_on_hold` (HTTP status 400)

  Anthropic has disabled the organization for trust and safety reasons. An organization disabled for any other reason, such as billing, does not get this code. `appeal_url`, when present, is where the organization can appeal.

## Example

```bash
curl https://api.anthropic.com/v1/models/$MODEL_ID \
    -H 'anthropic-version: 2026-10-21' \
    -H "Authorization: Bearer $ANTHROPIC_API_KEY"
```

### Response (200)

```json
{
  "id": "claude-opus-5-5",
  "capabilities": {
    "async_tools": {
      "supported": true
    },
    "batch": {
      "supported": true
    },
    "citations": {
      "supported": true
    },
    "code_execution": {
      "supported": true
    },
    "context_management": {
      "clear_thinking_20251015": {
        "supported": true
      },
      "clear_tool_uses_20250919": {
        "supported": true
      },
      "compact_20260112": {
        "supported": true
      },
      "supported": true
    },
    "effort": {
      "high": {
        "supported": true
      },
      "low": {
        "supported": true
      },
      "max": {
        "supported": true
      },
      "medium": {
        "supported": true
      },
      "supported": true,
      "xhigh": {
        "supported": true
      }
    },
    "image_input": {
      "supported": true
    },
    "pdf_input": {
      "supported": true
    },
    "server_tools": {
      "code_execution": {
        "supported": true
      },
      "supported": true,
      "web_search": {
        "supported": true
      }
    },
    "structured_outputs": {
      "supported": true
    },
    "thinking": {
      "supported": true,
      "types": {
        "adaptive": {
          "supported": true
        },
        "between_tools": {
          "supported": true
        },
        "disabled": {
          "supported": true
        },
        "enabled": {
          "supported": true
        }
      }
    }
  },
  "created_at": "2026-09-21T00:00:00Z",
  "deprecated_at": "2019-12-27T18:11:19.117Z",
  "display_name": "Claude Opus 5.5",
  "lifecycle": "active",
  "line": "opus",
  "max_input_tokens": 0,
  "max_tokens": 0,
  "retires_at": "2019-12-27T18:11:19.117Z",
  "type": "model"
}
```

## Example (Claude Platform on AWS)

```bash
curl https://aws-external-anthropic.$AWS_REGION.api.aws/v1/models/$MODEL_ID \
    -H 'anthropic-version: 2026-10-21' \
    --aws-sigv4 "aws:amz:$AWS_REGION:aws-external-anthropic" \
    --user "$AWS_ACCESS_KEY_ID:$AWS_SECRET_ACCESS_KEY" \
    -H "x-amz-security-token: $AWS_SESSION_TOKEN" \
    -H "anthropic-workspace-id: $ANTHROPIC_AWS_WORKSPACE_ID"
```

## Example (Google Cloud, Anthropic managed)

```bash
curl https://claude.googleapis.com/v1/projects/$ANTHROPIC_GOOGLE_CLOUD_PROJECT/locations/global/workspaces/$ANTHROPIC_GOOGLE_CLOUD_WORKSPACE_ID/invoke/v1/models/$MODEL_ID \
    -H 'anthropic-version: 2026-10-21' \
    -H "Authorization: Bearer $(gcloud auth application-default print-access-token)"
```