---
title: List Models
url: https://platform.claude.com/docs/en/api/models/list
---

# List Models

**GET** `/v1/models`

List available models.

The Models API response can be used to determine which models are available for use in the API. More recently released models are listed first.

## Query parameters

- `after_id: optional string`

  ID of the object to use as a cursor for pagination. When provided, returns the page of results immediately after this object.

- `before_id: optional string`

  ID of the object to use as a cursor for pagination. When provided, returns the page of results immediately before this object.

- `"lifecycle[]": optional array of "active" or "deprecated" or "retired"`

  Filter the list to models in any of the given lifecycle stages (`active`, `deprecated`, or `retired`). Up to 3 values. When omitted, the list contains the `active` and `deprecated` models; `retired` models appear only when `retired` is requested explicitly.

  maxItems: 3

  - `"active"`

  - `"deprecated"`

  - `"retired"`

- `limit: optional number`

  Number of items to return per page.

  Defaults to `20`. Ranges from `1` to `1000`.

  default: 20, minimum: 1, maximum: 1000

## Headers

- `"anthropic-version": optional string`

  The version of the Claude API you want to use.

  Read more about versioning and our version history [here](https://platform.claude.com/docs/en/api/versioning?sdk=http).

- `"anthropic-workspace-id": optional string`

  Optional header to select the Workspace for this request. The value is a Workspace ID (for example, `wrkspc_011CZkZaBF1tNoB5wlCeusgy`).

  Only needed for credentials that can act on more than one Workspace. A credential that belongs to a specific Workspace may omit it; if sent, it must match that Workspace.

## Returns

- `data: array of ModelInfo`

  - `type: "model"`

    Object type.

    For Models, this is always `"model"`.

    default: model

  - `id: string`

    Unique model identifier.

  - `capabilities: ModelCapabilities or null`

    Object mapping capability names to their support details. Keys are always present for all known capabilities.

    - `async_tools: CapabilitySupport`

      Whether the model accepts async tools: the `wait_20261101` tool, a `tool_result` whose `status` is `running`, and later results for the same tool call. When `supported` is false, a request that uses any of them gets a 400 from this model.

      - `supported: boolean`

        Whether this capability is supported by the model.

    - `batch: CapabilitySupport`

      Whether the model supports the Batch API.

    - `citations: CapabilitySupport`

      Whether the model supports citation generation.

    - `code_execution: CapabilitySupport`

      Whether code that the model runs in the code execution tool can call the request's other tools, as in programmatic tool calling and dynamic filtering for web search and web fetch. Support for the code execution tool itself is in `server_tools.code_execution`.

    - `context_management: ContextManagementCapability`

      Context management support and available strategies.

      - `clear_thinking_20251015: CapabilitySupport or null`

        Whether the clear_thinking_20251015 strategy is supported.

      - `clear_tool_uses_20250919: CapabilitySupport or null`

        Whether the clear_tool_uses_20250919 strategy is supported.

      - `compact_20260112: CapabilitySupport or null`

        Whether the compact_20260112 strategy is supported.

      - `supported: boolean`

        Whether this capability is supported by the model.

    - `effort: EffortCapability`

      Effort (reasoning_effort) support and available levels.

      - `high: CapabilitySupport`

        Whether the model supports high effort level.

      - `low: CapabilitySupport`

        Whether the model supports low effort level.

      - `max: CapabilitySupport`

        Whether the model supports max effort level.

      - `medium: CapabilitySupport`

        Whether the model supports medium effort level.

      - `supported: boolean`

        Whether this capability is supported by the model.

      - `xhigh: CapabilitySupport or null`

        Whether the model supports xhigh effort level.

    - `image_input: CapabilitySupport`

      Whether the model accepts image content blocks.

    - `pdf_input: CapabilitySupport`

      Whether the model accepts PDF content blocks.

    - `server_tools: ServerToolsCapability`

      Whether this model supports the web search and code execution server tools. `supported` is true when the model supports at least one of the tools. A supported tool can still be rejected for your organization, for example when an admin has turned web search off.

      - `code_execution: CapabilitySupport`

        Whether the model supports the code execution tool: true when the model supports at least one version of the tool, not necessarily every version.

      - `supported: boolean`

        Whether this capability is supported by the model.

      - `web_search: CapabilitySupport`

        Whether the model supports the web search tool: true when the model supports at least one version of the tool, not necessarily every version.

    - `structured_outputs: CapabilitySupport`

      Whether the model supports structured output / JSON mode / strict tool schemas.

    - `thinking: ThinkingCapability`

      Thinking capability and supported type configurations.

      - `supported: boolean`

        Whether this capability is supported by the model.

      - `types: ThinkingTypes`

        Supported thinking type configurations.

        - `adaptive: CapabilitySupport`

          Whether the model accepts thinking with type 'adaptive' (the model decides whether and how much to think).

        - `between_tools: CapabilitySupport`

          Whether the model accepts thinking with type 'between_tools' (thinking turned off, and any short progress updates the model writes between tool calls come back as thinking blocks). False exactly when a request that sends it gets a 400 from this model. A request that sends 'between_tools' can still be rejected for another reason, such as an effort level the model does not allow with thinking off.

        - `disabled: CapabilitySupport`

          Whether the model accepts thinking with type 'disabled' (thinking turned off). False exactly when a request that sends it gets a 400 from this model. True on a model that does not support thinking. A request that sends 'disabled' can still be rejected for another reason, such as an effort level the model does not allow with thinking off.

        - `enabled: CapabilitySupport`

          Whether the model accepts thinking with type 'enabled' (extended thinking with a caller-set `budget_tokens`).

  - `created_at: string`

    RFC 3339 datetime string representing the time at which the model was released. May be set to an epoch value if the release date is unknown.

    format: date-time

  - `deprecated_at: string or null`

    RFC 3339 datetime string representing the time of the model's most recent deprecation. Populated for `deprecated` and `retired` models; `null` while the model is `active`.

    format: date-time

  - `display_name: string`

    A human-readable name for the model.

  - `lifecycle: "active" or "deprecated" or "retired"`

    The model's current lifecycle stage.

    - `active`: The model is available for use, open to new adopters, and not scheduled for retirement.
    - `deprecated`: The model remains callable for organizations with existing access, but is headed for retirement and closed to new adopters.
    - `retired`: The model is no longer available for use; inference requests naming it fail. It remains in the catalogue as the historical record of its retirement.

    default: active

    - `"active"`

    - `"deprecated"`

    - `"retired"`

  - `line: ModelLine or null`

    The model line this model belongs to, such as `opus` for both Claude Opus 4.5 and Claude Opus 4.6. More lines may be added. `null` when the model belongs to no line; do not infer a line from the `id`.

    - `"haiku"`

    - `"sonnet"`

    - `"opus"`

    - `"fable"`

    - `"mythos"`

  - `max_input_tokens: number or null`

    Maximum input context window size in tokens for this model.

  - `max_tokens: number or null`

    Maximum value for the `max_tokens` parameter when using this model.

  - `retires_at: string or null`

    RFC 3339 datetime string representing the model's currently scheduled retirement date. The schedule can be revised until retirement occurs; `null` while the model is `active` or while no retirement is scheduled. A past date on a `deprecated` model means retirement is overdue, not that it has occurred: `lifecycle` is the retirement signal.

    format: date-time

- `first_id: string or null`

  First ID in the `data` list. Can be used as the `before_id` for the previous page.

- `has_more: boolean`

  Indicates if there are more results in the requested page direction.

- `last_id: string or null`

  Last ID in the `data` list. Can be used as the `after_id` for the next page.

## Errors

Any method can also return the general [HTTP errors](https://platform.claude.com/docs/en/api/errors?sdk=http).

Each code below is the value of `error.details.error_code` in the response body.

- `claude_code_key_creator_not_member` (HTTP status 400)

  The API key belongs to the Claude Code workspace, and the user who created it is no longer a member of the organization or of that workspace.

- `organization_on_hold` (HTTP status 400)

  Anthropic has disabled the organization for trust and safety reasons. An organization disabled for any other reason, such as billing, does not get this code. `appeal_url`, when present, is where the organization can appeal.

## Example

```bash
curl https://api.anthropic.com/v1/models \
    -H 'anthropic-version: 2026-10-21' \
    -H "Authorization: Bearer $ANTHROPIC_API_KEY"
```

### Response (200)

```json
{
  "data": [
    {
      "id": "claude-opus-5-5",
      "capabilities": {
        "async_tools": {
          "supported": true
        },
        "batch": {
          "supported": true
        },
        "citations": {
          "supported": true
        },
        "code_execution": {
          "supported": true
        },
        "context_management": {
          "clear_thinking_20251015": {
            "supported": true
          },
          "clear_tool_uses_20250919": {
            "supported": true
          },
          "compact_20260112": {
            "supported": true
          },
          "supported": true
        },
        "effort": {
          "high": {
            "supported": true
          },
          "low": {
            "supported": true
          },
          "max": {
            "supported": true
          },
          "medium": {
            "supported": true
          },
          "supported": true,
          "xhigh": {
            "supported": true
          }
        },
        "image_input": {
          "supported": true
        },
        "pdf_input": {
          "supported": true
        },
        "server_tools": {
          "code_execution": {
            "supported": true
          },
          "supported": true,
          "web_search": {
            "supported": true
          }
        },
        "structured_outputs": {
          "supported": true
        },
        "thinking": {
          "supported": true,
          "types": {
            "adaptive": {
              "supported": true
            },
            "between_tools": {
              "supported": true
            },
            "disabled": {
              "supported": true
            },
            "enabled": {
              "supported": true
            }
          }
        }
      },
      "created_at": "2026-09-21T00:00:00Z",
      "deprecated_at": "2019-12-27T18:11:19.117Z",
      "display_name": "Claude Opus 5.5",
      "lifecycle": "active",
      "line": "opus",
      "max_input_tokens": 0,
      "max_tokens": 0,
      "retires_at": "2019-12-27T18:11:19.117Z",
      "type": "model"
    }
  ],
  "first_id": "first_id",
  "has_more": true,
  "last_id": "last_id"
}
```

## Example (Claude Platform on AWS)

```bash
curl https://aws-external-anthropic.$AWS_REGION.api.aws/v1/models \
    -H 'anthropic-version: 2026-10-21' \
    --aws-sigv4 "aws:amz:$AWS_REGION:aws-external-anthropic" \
    --user "$AWS_ACCESS_KEY_ID:$AWS_SECRET_ACCESS_KEY" \
    -H "x-amz-security-token: $AWS_SESSION_TOKEN" \
    -H "anthropic-workspace-id: $ANTHROPIC_AWS_WORKSPACE_ID"
```

## Example (Google Cloud, Anthropic managed)

```bash
curl https://claude.googleapis.com/v1/projects/$ANTHROPIC_GOOGLE_CLOUD_PROJECT/locations/global/workspaces/$ANTHROPIC_GOOGLE_CLOUD_WORKSPACE_ID/invoke/v1/models \
    -H 'anthropic-version: 2026-10-21' \
    -H "Authorization: Bearer $(gcloud auth application-default print-access-token)"
```